# Claude Plugins — Community

> [!WARNING]
> **This repository is deprecated.** It will be archived and then deleted. Find plugins at [claude.ai/plugins](https://claude.ai/plugins) instead. Plugins you installed from this marketplace may stop loading, so please install them again from there.

Community-contributed plugins for [Claude Cowork](https://claude.com/product/cowork) and [Claude Code](https://claude.com/product/claude-code).

## What this repo is

A **read-only mirror** of the community plugin marketplace. The `.claude-plugin/marketplace.json` file here is the list of community plugins available to install. It is synced nightly from Anthropic's internal review pipeline.

Every plugin listed here has been submitted via [claude.ai](https://clau.de/plugin-directory-submission), passed automated security scanning, and been approved for distribution.

## Using this marketplace

### Claude Cowork

Install plugins from [claude.com/plugins](https://claude.com/plugins/).

### Claude Code

```bash
claude plugin marketplace add anthropics/claude-plugins-community
claude plugin install <plugin-name>@claude-community
```

## Submitting a plugin

Submit via **[clau.de/plugin-directory-submission](https://clau.de/plugin-directory-submission)**. Pull requests opened directly against this repo are closed automatically — all changes flow from the internal review pipeline.

## Related

- [anthropics/claude-plugins-official](https://github.com/anthropics/claude-plugins-official) — Anthropic-maintained plugins
- [anthropics/knowledge-work-plugins](https://github.com/anthropics/knowledge-work-plugins) — role-specific knowledge-work plugins
